# Small Business — Your AI Business Assistant

**By Anthropic**

One plugin that gives Claude everything it needs to help run your small
business: 44 skills spanning finance, sales, marketing, operations, and
hiring, plus a router that understands plain English.

You don't need to memorize anything. Just tell Claude what you need — "I'm
stressed about making payroll," "a customer is angry," "who owes me money?" —
and it picks the right skill and walks you through it. Every skill pauses
before taking action: nothing sends, posts, or gets paid without your say-so.

> **Important**: This plugin assists with small business workflows but does not
> provide financial, tax, legal, or HR advice. All outputs should be reviewed by
> you (and where appropriate, a qualified professional) before use.

---

## Getting started

1. Install the plugin. In Cowork, install it from
   [claude.com/plugins](https://claude.com/plugins/). In Claude Code:

   ```bash
   claude plugin marketplace add anthropics/knowledge-work-plugins
   claude plugin install small-business@knowledge-work-plugins
   ```
2. Say **"get me started"** — a 15-minute setup connects your first two
   tools, proves value with one real run, learns your business, and captures
   your brand so every report comes out in your colors.
3. From then on, just describe what you need.

No tools connected yet? Every skill still works — from a CSV export, a
pasted email, an uploaded PDF, or plain conversation. Connectors make it
deeper, never mandatory.

Already connected a tool before installing? You may see it listed twice:
once under your own connectors and once on this plugin's Connectors tab.
It is the same tool. Either entry works, the plugin uses whichever is
authorized, and you never need to connect both.

---

## What you can say

**Money & cash**
- "Can I make payroll?" · "Cash forecast" · "Close the books"
- "Pay the bills" · "Who owes me money?" · "Taxes" / "1099s"
- "Build me a report" · "My recurring reports, on schedule"

**Sales & growth**
- "Find me customers" · "Who should I call?" · "Call list"
- "Write this outreach" · "Fill my funnel" · "Win back quiet customers"
- "Quote this job" / "proposal" / "RFP" · "Update the CRM"

**Marketing**
- "Is my marketing working?" · "Weekly growth brief"
- "Make the content" · "Run this brief" · "My ads" · "SEO"
- "What should I promote?"

**Customers & reputation**
- "What are customers saying?" · "A customer is upset"
- "Check my orders — anything about to blow up?"

**Operations & people**
- "Go through my email" · "Brief me" · "Monday brief"
- "Reorder" / "stock" · "Write a job post" · "Screen these applications"
- "Review this contract" · "Grants" / "government bids"

**Make it yours**
- "Update my brand" — your colors and logo on every page, from one link
- "Automate this" — turn a task you repeat into a named skill
- "Connect to my ERP" — connect a tool that has no official connector

## The 44 skills

**Finance (12):** ap-processor · cash-flow-snapshot · close-month ·
invoice-chase · month-end-prep · pay-the-bills · payroll-prep · plan-payroll
· report-builder · report-pack · tax-prep · tax-season-organizer

**Sales & leads (8):** call-list · crm-autopilot · grow-pipeline ·
lead-finder · lead-triage · outreach-composer · reactivate · speed-to-lead

**Marketing (8):** ad-manager · canva-creator · content-strategy ·
growth-pulse · marketing-monday · review-reputation · seo-ai-visibility ·
social-content-engine

**Customers & proposals (4):** contract-review · grant-rfp-writer ·
proposal-builder · ticket-deflector

**Operations & hiring (5):** hiring-screener · inbox-manager ·
inventory-planner · job-post-builder · restock

**Briefings (2):** business-pulse · monday-brief

**Setup & building (5):** smb-onboard · smb-router · brand-style ·
build-agent · build-connector

Eleven of these (like close-month and plan-payroll) are workflows that chain
other skills together with an approval checkpoint at every step.

---

## How it keeps you safe

- **Approval gates everywhere.** Nothing is sent, posted, paid, or written
  to your systems without an explicit yes. Coding bills and paying bills are
  two separate approvals. Payroll is staged; you press the button.
- **No invented numbers.** A figure that can't be read is reported as
  unreadable, never guessed.
- **Your data stays yours.** Skills read what they need for the run and
  write only what you approve.

---

**Current version:** 1.35.4 — 2026-12-16
